# Engineering Plugin

A software engineering plugin primarily designed for [Cowork](https://claude.com/product/cowork), Anthropic's agentic desktop application — though it also works in Claude Code. Helps with standups, code review, architecture decisions, incident response, debugging, and technical documentation. Works with any engineering team — standalone with your input, supercharged when you connect your source control, project tracker, and monitoring tools.

## Installation

```bash
claude plugin marketplace add anthropics/knowledge-work-plugins
claude plugin install engineering@knowledge-work-plugins
```

## Commands

Explicit workflows you invoke with a slash command:

| Command | Description |
|---|---|
| `/standup` | Generate a standup update from your recent activity — commits, PRs, tickets, and chat |
| `/review` | Review code changes — security, performance, style, and correctness |
| `/debug` | Structured debugging session — reproduce, isolate, diagnose, and fix |
| `/architecture` | Create or evaluate architecture decisions — ADR format with trade-off analysis |
| `/incident` | Run an incident response workflow — triage, communicate, mitigate, and write postmortem |
| `/deploy-checklist` | Pre-deployment checklist — verify tests, review changes, check dependencies, confirm rollback plan |

All commands work **standalone** (paste code, describe your system, upload files) and get **supercharged** with MCP connectors.

## Skills

Domain knowledge Claude uses automatically when relevant:

| Skill | Description |
|---|---|
| `code-review` | Review code for bugs, security issues, performance, and maintainability |
| `incident-response` | Triage and manage production incidents — status updates, runbooks, postmortems |
| `system-design` | Design systems and services — architecture diagrams, API design, data modeling |
| `tech-debt` | Identify, categorize, and prioritize technical debt — build a remediation plan |
| `testing-strategy` | Design test strategies — unit, integration, e2e coverage, test plan creation |
| `documentation` | Write and maintain technical documentation — READMEs, API docs, runbooks, onboarding guides |

## Example Workflows

### Morning Standup

```
/standup
```

If your tools are connected, I'll pull your recent commits, PR activity, and ticket updates. Otherwise, tell me what you worked on and I'll format it.

### Code Review

```
/review https://github.com/org/repo/pull/123
```

Share a PR link, paste a diff, or point to files. Get a structured review covering security, performance, correctness, and style.

### Debugging an Issue

```
/debug Users are getting 500 errors on the checkout page
```

Walk through a structured debugging process: reproduce, isolate, diagnose, fix. I'll help you think through it systematically.

### Architecture Decision

```
/architecture Should we use a message queue or direct API calls between services?
```

Get a structured ADR with options analysis, trade-offs, and a recommendation.

### Incident Response

```
/incident The payments service is returning 503s
```

Start an incident workflow: triage severity, draft communications, track timeline, and generate a postmortem when resolved.

### Pre-Deploy Check

```
/deploy-checklist auth-service v2.3.0
```

Get a customized deployment checklist based on your service and what's changing.

## Standalone + Supercharged

Every command and skill works without any integrations:

| What You Can Do | Standalone | Supercharged With |
|-----------------|------------|-------------------|
| Standup updates | Describe your work | Source control, Project tracker, Chat |
| Code review | Paste diff or code | Source control (pull PRs automatically) |
| Debug sessions | Describe the problem | Monitoring (pull logs and metrics) |
| Architecture decisions | Describe the system | Knowledge base (find prior ADRs) |
| Incident response | Describe the incident | Monitoring, Incident management, Chat |
| Deploy checklists | Describe the deploy | CI/CD, Source control |

## MCP Integrations

> If you see unfamiliar placeholders or need to check which tools are connected, see [CONNECTORS.md](CONNECTORS.md).

Connect your tools for a richer experience:

| Category | Examples | What It Enables |
|---|---|---|
| **Source control** | GitHub, GitLab | PR diffs, commit history, branch status |
| **Project tracker** | Linear, Jira, Asana | Ticket status, sprint data, assignments |
| **Monitoring** | Datadog, New Relic | Logs, metrics, alerts, dashboards |
| **Incident management** | PagerDuty, Opsgenie | On-call schedules, incident tracking, paging |
| **Chat** | Slack, Teams | Team discussions, standup channels |
| **Knowledge base** | Notion, Confluence | ADRs, runbooks, onboarding docs |

See [CONNECTORS.md](CONNECTORS.md) for the full list of supported integrations.

## Settings

Create a local settings file at `engineering/.claude/settings.local.json` to personalize:

```json
{
  "name": "Your Name",
  "title": "Software Engineer",
  "team": "Your Team",
  "company": "Your Company",
  "techStack": ["Python", "TypeScript", "PostgreSQL", "AWS"],
  "defaultBranch": "main",
  "deployProcess": "canary"
}
```

The plugin will ask you for this information interactively if it's not configured.
